# eli5

Explain any topic like I'm 5.

```
/eli5 how does DNS work
```

Produces a HTML artifact with big pictures and very few words that explains the topic to someone who knows nothing about it.
